# Connectors directory
Source: https://claude.com/docs/connectors/directory

Browse verified and community MCP connectors in the Connectors Directory, one catalog for claude.ai, Claude Desktop, mobile, Claude Code, and Cowork

The Connectors Directory is a catalog of [MCP](/docs/connectors/building/mcp) servers that work across all Claude products: claude.ai, Claude Desktop, Claude Mobile, Claude Code, and Cowork.

The directory contains both verified connectors and community connectors. Verification isn't a security audit. [Connector verification](/docs/connectors/verification) explains what each label means.

> [!NOTE]
>
> All connectors in the directory are subject to the [Anthropic Software Directory Policy](https://support.claude.com/en/articles/13145358-anthropic-software-directory-policy) and the [Anthropic Software Directory Terms](https://support.claude.com/en/articles/13145338-anthropic-software-directory-terms).

## Understand how the directory works

* The same catalog serves claude.ai, Cowork, Desktop, mobile, and Claude Code
* Directory connectors are eligible for **Suggested Connectors**, which are in-chat recommendations shown when relevant to the user's task. Every directory entry is included automatically
* Ranking is usage-based, similar to other app stores
* No domain-ownership proof (DNS or `.well-known`) is required. That requirement applies only to the open MCP Registry, not the Anthropic Directory
* The help-docs link shown in the in-product connector setup flow is not partner-customizable

Directory connectors and custom connectors run on the same infrastructure. See [directory vs custom](/docs/connectors/building/directory-vs-custom).

## Browse the directory

Access the Connectors Directory through:

* **[claude.ai/customize/connectors](https://claude.ai/customize/connectors)** for your own account
* **[Organization settings > Connectors](https://claude.ai/admin-settings/connectors)** for Team and Enterprise Owners

On Team and Enterprise plans, an Owner adds a connector for the organization, and members then connect with their own account. On Enterprise plans, a member whose custom role includes managing the organization's libraries can add one too.

## Request a connector on a Team plan

On Claude Team plans, members who do not have permission to enable connectors see a **Request** button on each directory connector instead of a connect action. Selecting **Request** sends the request to your organization's Owners. The button changes to **Requested** while the request is pending.

If you are an Owner on a Team plan, member requests appear in two places:

* **[Organization settings > Connectors](https://claude.ai/admin-settings/connectors)** shows a **Requested by your team** section above the connector list
* The **Requests** tab under [**Notifications**](https://claude.ai/admin-settings/notifications?tab=requests) in **Organization settings** lists each requested connector

From either location you can enable the connector for your organization or dismiss the request. Claude shows the requesting member the outcome the next time they open the connectors directory.

## How Claude suggests connectors

Claude can suggest a connector when your request needs an app or service, whether or not you've connected it. In chat on [Team and Enterprise plans](https://claude.com/pricing), Claude suggests connectors from the ones your organization has added. To get one your organization hasn't added, see [Request a connector on a Team plan](#request-a-connector-on-a-team-plan).

You don't need to name the connector, unless it's for shopping. For example, if you ask Claude to find a trail to hike this weekend, Claude can suggest a connector for a trail-finding app.

Claude doesn't take payment to recommend any connected app. There are no sponsored rankings, no paid placements, and no advertising.

### When Claude asks you to choose a connector

Claude can ask you to choose before it uses some connectors, such as those for music, restaurant booking, and rides. When it asks, you see the connectors that fit your request, and Claude waits for your choice even if you've already connected one of them. Claude can skip that step when you name the connector, have used it for that kind of request before, or have told Claude to use it.

Claude can use other connectors you've connected without asking you to choose.

### Turn off connector suggestions

To stop Claude from searching the directory for connectors to suggest, go to [**Settings > Capabilities**](https://claude.ai/settings/capabilities) on claude.ai or in the Claude desktop app, and turn off the **Connector search** toggle. The toggle is on by default. Your connectors stay connected when you turn it off. In new chats, Claude also stops [asking you to choose a connector](#when-claude-asks-you-to-choose-a-connector). To get suggestions in new chats, turn the **Connector search** toggle back on.

To stop Claude from using a connector in a conversation, see [Use the connector in a conversation](/docs/connectors/getting-started#use-the-connector-in-a-conversation). To sign Claude out of the service or set which tools need your approval, see [Manage or disconnect a connector](/docs/connectors/getting-started#manage-or-disconnect-a-connector).

## Recognize when a connector's endpoint changes

Occasionally a provider updates the endpoint URL behind its directory listing, for example moving a server from `https://mcp.example.com/sse` to `https://mcp.example.com/mcp`. This is a routine change on the provider's side. Here is what you may notice in Claude:

* **Your existing connection keeps working.** Connectors you added before the change keep using the endpoint they were installed with, and your authentication is unaffected
* **It appears as a custom connector.** Because your connector no longer matches the updated directory listing, it's labeled as custom instead of showing as a named directory connector
* **The directory listing shows as not installed.** Adding the connector from the directory again without removing the original gives you two connections: your original one and a new one on the updated endpoint

To move to the new endpoint, remove the connector and re-add it from the directory. Claude prompts you to authenticate with the service again.

## Submit to the directory

Organizations can submit their MCP servers for review and inclusion in the directory:

**1. Review the submission guidelines**

Review the [submission guidelines](/docs/connectors/building/submission).

**2. Meet the standards**

Ensure your server meets security and compatibility standards.

**3. Submit in the developer portal**

Submit through the developer portal at [claude.ai/directory/manage](https://claude.ai/directory/manage).

Anyone on a paid Claude plan can submit, and on Team and Enterprise an Owner submits; see [who can submit to the directory](/docs/directory/publish#confirm-you-can-submit-to-the-directory) for the role and organization requirements. After publication, the same dashboard shows your server's health and usage; see [Manage your directory listing](/docs/connectors/building/managing-your-listing).

## Next steps

* [Connector verification](/docs/connectors/verification): what the Verified and Community labels mean
* [Get started with connectors](/docs/connectors/getting-started): set up a connector and use it in conversations
* [Build an MCP server for Claude](/docs/connectors/building/index): create your own MCP server