# Get started with connectors
Source: https://claude.com/docs/connectors/getting-started

Connect Claude to an app or service from the Connectors directory, turn the connector on in a conversation, and manage or disconnect it later.

A connector links Claude to an outside app or service, such as your calendar, your documents, or your issue tracker, so Claude can find information there and take actions for you.

This page is for anyone who wants to add a connector to their own Claude account, in claude.ai or the Claude desktop app. You connect one from Anthropic's directory, use it in a conversation, and learn where to turn it off or disconnect it afterward.

If you already know which connector you want, open the [Connectors directory](https://claude.ai/customize/connectors) and follow [Add a connector from the directory](#add-a-connector-from-the-directory).

> [!NOTE]
>
> * If the service you want isn't in the directory and you have its server URL, see [Add a connector that isn't in the directory](/docs/connectors/custom/add-unlisted#add-a-connector-by-url)
> * If you're building a connector, see [Build an MCP server for Claude](/docs/connectors/building/index)
> * If you're a Team or Enterprise Owner deciding which connectors your organization offers, see [Browse the directory](/docs/connectors/directory#browse-the-directory) to add them from organization settings and handle member requests

## Before you begin

To add a connector you need:

* A Claude account, signed in at claude.ai or in the Claude desktop app
* An account with the service you're connecting. That service is run by its provider, which may require its own account or paid plan. Some connectors let you sign up with your Claude account while you connect

On Team and Enterprise plans, an Owner adds a connector for the organization, and members then connect with their own account.

## Add a connector from the directory

The Connectors directory lists the connectors that Anthropic and other providers offer.

**1. Open the Connectors directory**

Go to the [Connectors directory](https://claude.ai/customize/connectors). In the desktop app, select **Customize** in the sidebar, then **Connectors**. If the sidebar shows **Plugins** instead, select **Plugins**.

**2. Find the connector**

If you see **Discover**, select it. Enter a service name in the search box, or look through the categories, then select a connector to open its page.

Each listing carries a Verified or Community label. [Connector verification](/docs/connectors/verification) explains what each one means.

**3. Start the connection**

Select **Connect to Claude** or **Add**, whichever the page shows. Some connectors first ask for details such as a server URL or the region your account is hosted in. Enter them and continue.

On a Team or Enterprise plan, what you see depends on whether the connector has been added for your organization:

* If it hasn't, you see **Request** or a note to ask an organization Owner instead of a connect button. [Request a connector on a Team plan](/docs/connectors/directory#request-a-connector-on-a-team-plan) covers what happens next
* If it hasn't and you're an Owner, select **Connect for your team** or **Make available to org members** to add the connector for everyone in your organization. If the connector's page has an **Admin** menu, find the option there. Then connect your own account with **Connect to Claude** or **Add**, whichever the page shows

**4. Sign in to the service**

If Claude asks **How do you want to sign in?**, select **Continue with Claude** to sign up or sign back in with your Claude account. For any other login, select **Use a different login**.

Claude takes you to the service's sign-in page:

* On claude.ai, the page opens in the same browser tab
* In the desktop app, the page opens in your browser

Sign in, review the access Claude asks for, and approve it.

A connector that doesn't use sign-in connects as soon as you select the button, with no page to visit.

**5. Confirm the connection**

When sign-in finishes and you're back in Claude, the connector is in the list of [your connectors](https://claude.ai/customize/connectors/yours), with no **Connect** button.

## Use the connector in a conversation

A connected connector is available in your conversations on the web, desktop, and mobile. You choose in each conversation whether Claude can use it.

**1. Make sure the connector is on**

In a new or existing chat, select **+** in the message box and find the connector under **Connectors** or **Plugins**. The toggle next to it controls whether Claude can use the connector in this conversation. If it's off, turn it on.

**2. Ask for something the service holds**

Send a message that needs the service, such as "What's on my calendar tomorrow afternoon?" for a calendar connector or "Summarize the open issues assigned to me" for an issue tracker.

**3. Approve the tool call**

Claude can ask for your approval before it uses one of the connector's tools. Select **Allow once** to continue, or **Always allow** to skip the prompt for that tool from now on. You can change this later under the connector's [tool permissions](#manage-or-disconnect-a-connector).

To stop Claude from using a connector in a conversation, select **+** in the message box and turn off the connector's toggle. Outside a project, turning the toggle off also turns the connector off in your new chats until you turn it back on. The connector stays connected: Claude is still signed in to the service on your account, and you can turn the toggle back on later. To sign Claude out of the service entirely, [disconnect the connector](#manage-or-disconnect-a-connector).

## Choose when Claude loads connector tools

The more connectors you turn on, the more room in the chat their tools can take up. To set when you'd like Claude to load those tools, go to [**Settings > Capabilities**](https://claude.ai/settings/capabilities) on claude.ai or in the Claude desktop app, and select an option from the **Connectors in new chats** menu. You can leave **Connectors in new chats** on the default.

A connector gives Claude tools, which are the actions Claude can take in the service, such as searching your calendar. Choose the option that fits how you use your connectors:

* **Only when a chat needs them**: Claude searches for a tool when your request calls for it. This leaves more room in the chat for your messages and files, but Claude may take an extra step first
* **At the start of every chat**: In some chats, Claude can use a tool without searching for it first. In other chats, Claude still searches for a connector's tools. Loaded tools leave less room in the chat for your messages and files

To change the option in a chat you've already started, select **+** in the message box, find **Tool access** under **Connectors** or under **Plugins > Connectors**, and select an option. There, **Only when a chat needs them** is named **Load tools when needed**, and **At the start of every chat** is named **Tools already loaded**.

The option you select under **Tool access** applies to that chat. Outside a project, it also becomes your **Connectors in new chats** setting. In a project, it can too.

## Manage or disconnect a connector

Everything about a connector you've added is on its own page. Go to [your connectors](https://claude.ai/customize/connectors/yours) and select the connector. From that page you can:

* **Set tool permissions**: under **Tool permissions**, choose **Always allow**, **Needs approval**, **Always ask**, or **Blocked** for each group of tools or for a single tool. To have Claude ask even in **Auto** mode, select [**Always ask**](/docs/cowork/safety#have-claude-always-ask-before-using-a-connector-tool). Not every account has this option.
* **Disconnect**: select **Disconnect**, on the page or in its three-dot menu, to sign Claude out of the service. The connector's page then shows **Connect**, so you can sign in again later
* **Remove**: open the three-dot menu and select **Remove** to take the connector off your account. On Team and Enterprise plans, an Owner removes a connector for the organization from **Organization settings > Connectors**

If Claude loses access to the service later, the connector's row shows **Reconnect**. Select it and sign in again.

## Where connectors work

Connectors work across the Claude apps. Each app supports these kinds:

* **claude.ai on the web**: remote connectors, including MCP Apps that display interactive content in the conversation
* **Claude desktop app**: remote connectors, plus local connectors installed as desktop extensions
* **Claude mobile app**: remote connectors
* **Claude Code**: the connectors you add in claude.ai are available in Claude Code, in the terminal and in cloud sessions, when you sign in with your Claude account. See [Use MCP servers from claude.ai](https://code.claude.com/docs/en/mcp#use-mcp-servers-from-claude-ai)
* **Cowork**: connectors and plugins

Most connectors are remote services that you sign in to, as the steps on this page describe. A local connector is a desktop extension, packaged as an MCP Bundle (MCPB), that runs on your computer in the Claude desktop app. To add one, see [Install a local connector in the desktop app](/docs/connectors/custom/add-unlisted#install-a-local-connector-in-the-desktop-app).

## Next steps

* [Connectors directory](/docs/connectors/directory): how the directory is organized and how requests work on a Team plan
* [Add a connector that isn't in the directory](/docs/connectors/custom/add-unlisted): connect Claude to any remote MCP server by its URL, or install a desktop extension
* [Install and use plugins](/docs/plugins/overview#bundled-connectors): add a plugin that bundles connectors with the skills that use them
* [Connectors, skills, and plugins](/docs/extend/overview): decide which of the three fits what you want Claude to do