# Use interactive connectors
Source: https://claude.com/docs/connectors/interactive

Work in a connector's own app inside a Claude conversation: find interactive connectors, know what asks for approval, and turn their tools off.

An interactive connector lets you work in a connected service, such as a task tracker or analytics tool, without leaving your conversation with Claude. When you ask for something the connector can show, Claude displays an app from that service in the conversation, and you can click, filter, or edit in it. Some of what you select in the app takes effect in the service immediately, so know [what asks for your approval](#approvals-in-an-interactive-connector) before you start.

For example, ask Claude about a project, and your task tracker's connector displays the project board, where you can check off tasks as you work. To see a different project, ask Claude for it.

You can use interactive connectors in [claude.ai](https://claude.ai) on the web, in the [Claude desktop app](https://claude.com/download), and in Claude for [iOS](https://apps.apple.com/us/app/claude-by-anthropic/id6473753684) and [Android](https://play.google.com/store/apps/details?id=com.anthropic.claude). Each developer builds their own app, so what you see and what you can do vary from one connector to the next.

> [!NOTE]
>
> These cases are covered on other pages:
>
> * **Adding your first connector**: see [Get started with connectors](/docs/connectors/getting-started)
> * **Building an app for your own connector**: see [Get started with MCP Apps](/docs/connectors/building/mcp-apps/getting-started)
> * **Charts and diagrams that Claude makes itself**: see [Custom visuals in chat and Cowork](https://support.claude.com/en/articles/13979539-custom-visuals-in-chat-and-cowork)

## Find an interactive connector

To see only interactive connectors, look for **In-chat UI** in the Connectors directory:

* **claude.ai and the desktop app**: open the directory's [In-chat UI list](https://claude.ai/directory/in-chat-ui)
* **Claude for iOS and Android**: select **+** in the message box, select **Connectors**, then select **+** at the top of the page to open the directory. If a menu opens, select **Browse connectors**. In the directory, open the sort and filter menu and select **In-chat UI**. A connector's row can also show an **Interactive** label.

To connect one in claude.ai or the desktop app, follow [Add a connector from the directory](/docs/connectors/getting-started#add-a-connector-from-the-directory). The app comes with the connector, so there's nothing else to turn on.

## Use an interactive connector in a conversation

The steps are the same in each app. In Claude for iOS and Android, **+** opens a menu where you select **Connectors** to see your connectors.

**1. Make sure the connector is on**

In the message box, select **+** and find the connector under **Connectors** or **Plugins**. If its toggle is off, turn it on.

**2. Ask for something the connector can show**

For example, ask "Show my open tasks" for a task tracker. If more than one of your connectors could answer, name the service you want in your message, or turn the others off in the **+** menu.

**3. Approve the tool if Claude asks**

Select **Allow once**, or **Always allow** so that Claude doesn't ask about that tool next time.

**4. Work in the app**

Depending on the connector, you can filter a list, check off a task, or send a message you drafted.

If the app doesn't appear, check that the connector is on in the **+** menu, then ask again and name the service in your message. For more to try, see [The interface isn't appearing](https://support.claude.com/en/articles/13454812-use-interactive-connectors-in-claude#h_99978507e0) in the Help Center.

To see something else, ask Claude. It can add a new copy of the app to the conversation. The earlier copy stays where it was and can be out of date, so work in the newest one.

If an app has a full-screen button, use it to give a document or a dashboard more room. The message box stays on screen, so you can keep asking Claude while you work.

## Approvals in an interactive connector

An action in the connected service can start with Claude or with the app:

* **Claude uses one of the connector's tools**: [your settings decide when Claude asks](#when-claude-asks-before-using-a-tool)
* **The app uses a tool**: an app can use its own connector's tools without a prompt, such as when you select something in it, within the access you allowed when you connected the connector. The change can happen in the service immediately. Check what a button does before you select it, as you would on the service's own site.
* **The app sends Claude a message**: Claude acts on it only with your agreement. You agree by allowing the message or by sending it yourself from the message box. If you select **Always allow** for an app's messages, Claude can act on later ones without asking. To make Claude ask again, change this under the connector's [tool permissions](/docs/connectors/getting-started#manage-or-disconnect-a-connector).

### When Claude asks before using a tool

Check these settings to know whether Claude asks you first:

* **The tool's permission**: each tool has a setting, such as **Always allow**, **Needs approval**, or **Blocked**. Claude skips the question for a tool you've set to **Always allow**. A tool starts at **Needs approval**, unless its connector comes with that tool already allowed. To change it, go to the connector's [tool permissions](/docs/connectors/getting-started#manage-or-disconnect-a-connector).
* **Permission mode in the message box**: if your message box has this setting, you choose **Manual** or **Auto**, and your choice applies to the whole conversation. In **Manual**, Claude asks before it uses a **Needs approval** tool. In **Auto**, Claude can use that tool without asking, unless an automated check flags the action as risky. New conversations can start in **Auto**, so check the mode before you start. Find the setting in the message box:
  * **claude.ai and the desktop app**: select the button that shows the current mode, **Manual** or **Auto**, to open the **Permission mode** menu
  * **Claude for iOS and Android**: select **+**. The **Permission** row shows the current mode. Select the row, then select **Manually approve** for **Manual** or **Automatically approve** for **Auto**.
* **Your organization's setting**: on [Team and Enterprise plans](https://claude.com/pricing), Claude may still ask before using a tool that can make changes, even at **Always allow** or in **Auto**, unless an admin allows it.

To approve each use of a tool yourself, leave the tool at **Needs approval** and select **Manual**. For more on **Manual** and **Auto**, see [Choose how much Claude checks with you](https://support.claude.com/en/articles/16761823-claude-cowork-and-chat-are-one-claude#h_31a2a65ab3) in the Help Center.

## Turn interactive tools off

If you don't want a connector's app in your conversations, block the tool that opens it. Claude then can't use that tool at all, so a request that used to bring up the app, such as "Show my open tasks", may get no answer. The connector's other tools keep working.

### Block interactive tools for yourself

In claude.ai on the web and in the desktop app, follow these steps:

**1. Open the connector**

Go to [your connectors](https://claude.ai/customize/connectors/yours) and select the connector.

**2. Find the interactive tools**

Under **Tool permissions**, find **Interactive tools**.

**3. Block the tools**

Select **Blocked** for the whole group or for a single tool.

In Claude for iOS and Android, select **+** in the message box, select **Connectors**, and select the connector to see its tools. Each tool has the same **Blocked** choice. The mobile apps list the tools without an **Interactive tools** group, so note the tools' names on the web first.

To use the tool again, select **Needs approval** or **Always allow** in the same place.

### Block interactive tools for your organization

On [Team and Enterprise plans](https://claude.com/pricing), an Owner can block a tool for everyone in the organization. First, note which tools to block: open the connector in [your connectors](https://claude.ai/customize/connectors/yours) and look under **Interactive tools**. Then follow these steps:

**1. Open the connector in organization settings**

Go to [**Organization settings > Connectors**](https://claude.ai/admin-settings/connectors) and select the connector.

**2. Find the tool permissions**

Find **Tool permission restrictions** or **Tool permissions**. If you see tabs, look under **Tools** or **Configuration**. If no tools are listed, connect the connector with your own account first.

**3. Restrict each interactive tool**

Select **Blocked** for each interactive tool.

The restriction applies to everyone in your organization who uses the connector, and individual users can't override it. For what else an Owner can restrict, see [Restrict actions within connected services](https://support.claude.com/en/articles/11176164-use-connectors-to-extend-claude-s-capabilities#h_9fa8289074) in the Help Center.

## How much to trust an app

An app is provided by the connector's developer, who is responsible for the content shown, so trust an app only as far as you trust that developer. To see how closely Anthropic has reviewed a connector, check its label against [Connector verification](/docs/connectors/verification). Claude can also mark a connector **Unverified** while its app is open. That mark goes with the [Custom](/docs/connectors/verification#custom) label: the connector was added by its address, not from the directory, and Anthropic hasn't reviewed it.

Claude also limits what any app can do:

* **Where the app runs**: in a sandboxed frame
* **What the app can contact**: a connector has to declare in advance which external domains its app needs
* **What the app can do in the service**: what you allowed when you connected the connector
* **Camera and microphone**: on iOS, an app can use them only after you allow it. On Android, an app can't use them.

## Next steps

* [Get started with connectors](/docs/connectors/getting-started): add, turn off, or disconnect a connector
* [Connector verification](/docs/connectors/verification): what the Verified, Community, and Custom labels mean
* [Connectors directory](/docs/connectors/directory): how the directory is organized