# Connector verification
Source: https://claude.com/docs/connectors/verification

How Anthropic reviews connectors in the directory, what the Verified, Community, and Custom labels mean, and how to stay safe with third-party connectors.

The [Connectors Directory](/docs/connectors/directory) lists connectors from Anthropic and from third-party developers, and each one shows how much Anthropic has reviewed it. Use this page to understand what those labels mean before you connect one.

> [!NOTE]
>
> If you build connectors and want yours listed, see [List your own connector](#list-your-own-connector).

## Connector labels

A connector's label reflects the level of review it received. The label affects how the connector is displayed and discovered in the directory. It also affects some of what a connector can do in Claude, such as whether an MCP App's [embedded websites](/docs/connectors/building/mcp-apps/embedded-sites#where-embedded-sites-load) and [entry points](/docs/connectors/building/mcp-apps/entry-points) are available. Once connected, a Community connector's tools have the same capabilities and access as any connector you grant.

### Verified

Anthropic has tested a Verified connector's tools for quality and compatibility, and it met the [Software Directory Policy](https://support.claude.com/en/articles/13145358-anthropic-software-directory-policy) requirements at the time of review. Verified connectors show a checkmark next to their name.

Verification means Anthropic has reviewed the connector more closely than a Community connector. It isn't a security audit or a guarantee of how the connector will perform. The developer operates the connector and controls its tools, which can change after review.

### Community

A third-party developer built a Community connector. Anthropic screens Community connectors before listing them but hasn't reviewed them in depth. Anthropic doesn't control the tools a Community developer makes available and can't guarantee they will work as intended or won't change, so only connect to developers you trust.

Community connectors show a **Community** label in the directory and in [your connectors](https://claude.ai/customize/connectors/yours). On the connector's page, Claude explains what the label means.

### Custom

You added a Custom connector yourself, and Anthropic hasn't reviewed it. While a Custom connector's MCP App is open, Claude can mark the connector **Unverified**. [Custom connectors](/docs/connectors/custom/add-unlisted#add-a-connector-by-url) explains how to add one.

## Directory listing versus custom connectors

The directory is a catalog of connectors, and listing is optional. Connectors in the directory and custom connectors you add yourself use the same technology, so if you have a connector's URL, you can add it as a custom connector whether or not it's in the directory.

Listing a connector in the directory makes it discoverable by other people and gives it a review label: a checkmark if Anthropic has verified it, or **Community** if Anthropic has screened it but not reviewed it in depth. Listing doesn't change the tools the connector exposes. [Directory vs custom](/docs/connectors/building/directory-vs-custom) has a detailed comparison.

## Stay safe with third-party connectors

Whatever the label, this advice applies to any connector built by someone other than Anthropic:

* Only connect to servers from developers and organizations you trust
* A connector's developer controls which tools it exposes and can change them at any time
* Anthropic doesn't run a third-party connector's servers and doesn't control how it handles your data
* Carefully review requested permission scopes during authentication
* Stay aware of prompt injection risks, even though Claude has built-in protections
* Monitor for unexpected changes in tool behavior

For more, see [security and privacy](/docs/connectors/custom/add-unlisted#security-and-privacy) for custom connectors.

## List your own connector

If you build connectors and want yours in the directory, start with the [connector pre-submission checklist](/docs/connectors/building/review-criteria) and then [submit your connector](/docs/connectors/building/submission).

When you submit a server, Anthropic scans it automatically for policy compliance and, by default, approves it as a Community connector, which you then [publish](/docs/connectors/building/submission#after-you-submit). Anthropic may then escalate listings flagged as highly useful to Claude users to Verified review, which is higher touch and slower, and in which reviewers run a functional test of each tool. That escalation is assessed automatically. There's no separate application for the **Verified** label.

## Related resources

* [Connectors Directory](/docs/connectors/directory): browse and connect Verified and Community connectors
* [Custom connectors](/docs/connectors/custom/add-unlisted#add-a-connector-by-url): add a connector by URL, and the security and privacy guidance that applies
* [Publish to the directory](/docs/directory/publish): the developer's overview of submitting a connector or plugin